# Connect Claude Desktop to Claude for Government
Source: https://claude.com/docs/government/deploy-desktop/configure

Connect Claude Desktop to Claude for Government: the bootstrap URL, device profiles for macOS, Windows, and Linux, network hosts, updates, and troubleshooting.

> **Who this is for:** IT administrators who install Claude Desktop on agency devices and connect it to Claude for Government.

A fresh install of Claude Desktop connects to claude.ai. To connect it to Claude for Government instead, each device needs a setting that tells the app where to reach Claude for Government, and on managed devices the configuration profile also hides the claude.ai sign-in option. Once that setting is in place, everything else that governs the app (which products and features are available, model access, [connectors](/docs/government/connectors/overview), usage limits, a banner message) is controlled through the [tenant](/docs/government/tenant-admin/configuration) and [organization](/docs/government/org-admin/configuration) configuration pages in this portal and delivered to each user when they sign in.

## Choose how to deploy

* **[Configure a single machine](#configure-a-single-machine)** to confirm the app works on a representative device before a wider rollout, or to set up a small group of devices. An administrator installs the app on each device and enters the [bootstrap address](#the-bootstrap-address) in the app's built-in configuration window. On a device set up this way, the user can still sign in to claude.ai.
* **[Deploy to your fleet](#deploy-to-your-fleet)** for a production rollout. Your device management system (for example Intune, Configuration Manager, or Jamf) installs the app with elevated rights and pushes the address as a configuration profile, so end users need no administrator rights to install it.

## Before you begin

* **User accounts exist.** Claude Desktop signs users in to the same accounts as this portal. For each user, including your own test account, check with your tenant administrators that the user can sign in (a [routing rule](/docs/government/tenant-admin/identity-and-access) covers them) and has a [seat tier](/docs/government/org-admin/seat-tiers) with at least one model enabled.
* **Devices and browsers can reach the hosts they need.** Allow the hosts under [Network access](#network-access).
* **The device meets Claude Desktop's requirements.** See the Claude Desktop [system requirements](/docs/third-party/claude-desktop/installation#system-requirements) for macOS and Windows device requirements. For a Windows fleet, work through the [Windows fleet checklist](/docs/government/deploy-desktop/windows-checklist).
* **Devices used for Code have the software your users' work needs.** Code runs its commands with the software installed on the device. Cowork and Advanced file analysis in Chat run theirs in the app's own virtual machine, which includes Python. For Git on Windows, see [Installer and packaging](/docs/government/deploy-desktop/windows-checklist#installer-and-packaging).
* **You have the installer.** The [macOS deployment guide](https://support.claude.com/en/articles/12611117-deploy-claude-desktop-for-macos) and the [Windows deployment guide](https://support.claude.com/en/articles/12622703-deploy-claude-desktop-for-windows) cover where to download the installer and how to distribute it.
* **The app is current.** Deploy Claude Desktop 3.1623.4 or later.

### Network access

Connections to the Claude for Government host and its sign-in service use HTTPS on port 443. Claude for Government does not publish IP addresses for its host or its sign-in service, so allowlist both by hostname.

If Anthropic provided your agency with a custom host, also allow the app and the browser to reach the standard Claude for Government host, which your Anthropic representative can name.

* **App traffic.** Allow Claude Desktop on every device to reach the Claude for Government host, which carries the app's configuration and model inference.
* **Browser sign-in traffic.** Allow the browser on every device to reach the Claude for Government host, the Claude for Government sign-in service (a separate host that your Anthropic representative provides), and your agency's identity provider. Sign-in happens in each user's default browser, not in the app.
* **`downloads.claude.ai`.** From this host the app downloads the agent helper described under [Endpoint security software](/docs/third-party/claude-desktop/installation-troubleshooting#endpoint-security-software), which Chat, Cowork, and Code all need, and the Cowork workspace, which Cowork tasks and Advanced file analysis in Chat need. The app downloads each one whenever the device does not already have the version that the app needs. The [offline installer](/docs/third-party/claude-desktop/offline-installation) includes them.
* **Hosts for icons, previews, and widgets.** For connector icons, the artifact preview frame, and the interactive widgets that some connectors display, the app reaches the hosts listed under Non-essential services in [Required egress paths](/docs/third-party/claude-desktop/telemetry#required-egress-paths), including `www.claudeusercontent.com` and `www.google.com`. If traffic is blocked, the app will run without icons, previews, and widgets.
* **Update hosts.** On macOS and Windows, while [automatic updates](#automatic-updates) are on, also allow the hosts listed under Auto-updates in [Required egress paths](/docs/third-party/claude-desktop/telemetry#required-egress-paths). If your network blocks an update feed host listed there, allow `releases.claude.com` in its place and have a tenant administrator or organization owner turn on the [**Check for updates on releases.claude.com**](/docs/government/config/settings#check-for-updates-on-releases-claude-com) switch on the Config page.
* **Hosts your tools and connectors use.** Allow the hosts you add to [Allowed network hosts](/docs/government/config/settings#allowed-network-hosts) (such as package registries), the addresses of any connectors you configure on the Config page (including Microsoft 365 if you set up that connector), and your telemetry collector if you set one.
* **Proxies.** The app supports routing its traffic through your network's proxy server, as the [Security and data handling](/docs/government/security/security-and-data-handling#network-egress-required-domains-and-proxies) page describes. If your proxy inspects TLS, validate sign-in, sending a message, and a shell command that Claude runs on a pilot device before rollout. See also [Network proxy](/docs/third-party/claude-desktop/network-proxy) in the Claude Desktop documentation.

## The bootstrap address

The setting that holds the address is called `bootstrapUrl`, and its value is the Claude for Government host followed by the fixed path `/gateway-api/user/bootstrap`.

```text theme={null}
https://<claude-for-government-host>/gateway-api/user/bootstrap
```

The Claude for Government host is the same domain name you use to access Claude for Government. If you are unsure of it, ask your Anthropic representative. The app uses the address exactly as entered, so include the full path.

Use the host exactly as it was provided to your agency. An alias that your agency sets up on its own, such as a DNS record, redirect, or reverse proxy under your own domain that forwards to Claude for Government, does not work as the bootstrap address. The app accepts sign-in addresses only on the host in `bootstrapUrl`, and Claude for Government answers sign-in only on the host provided to your agency, so the app cannot sign in through such an alias.

### How the app uses the bootstrap address

The address is the same for every device and user in your agency and carries no credentials or user information, so the same profile is safe to push to your whole fleet. A request to the address without a signed-in session is refused.

When a user chooses **Sign in with your organization**, the app asks the Claude for Government host to start a sign-in, shows the pairing code it receives, and opens the host's sign-in page in the user's default browser. That page asks for the user's agency email address, then sends the browser to the sign-in service and on to your agency's identity provider. After signing in, the user acknowledges the system-use notification, confirms that the code shown in the browser matches the one in the app, and approves.

Claude for Government then issues the app a session for that user, which the app stores encrypted on the device.

The configuration that the app downloads for a user includes [product availability](/docs/government/config/settings#product-availability), [tools, connectors, and plugins](/docs/government/config/settings#integrations), [network and folder limits](/docs/government/config/settings#sessions-and-access), [a banner message](/docs/government/config/settings#appearance), and [telemetry, update, and restart settings](/docs/government/config/settings#compliance-and-telemetry), all of which you manage in this portal. The models the user can choose come from the user's [seat tier](/docs/government/org-admin/seat-tiers).

## Configure a single machine

<video aria-label="Video walkthrough: Pilot Claude Desktop on one machine" />

Video: Pilot Claude Desktop on one machine (1 min 48 s). Narrated with an AI-generated voice, with on-screen captions.

[Transcript](/docs/government/video-walkthroughs#pilot-claude-desktop-on-one-machine)

Claude Desktop has a built-in configuration window that is hidden until you enable developer mode. These steps use it to set the address on one machine.

**1. Launch the app without signing in**

Install Claude Desktop on the test machine and open it. On Windows, the installer registers a Windows system service, so it must run as a local administrator. The claude.ai sign-in screen appears; this is expected before the app is configured. Stay on this screen.

**2. Enable developer mode**

From the **Help** menu, choose **Troubleshooting**, then **Enable Developer Mode**, and confirm the prompt. On Windows the **Help** menu is under the application menu (☰) on the sign-in screen. The app relaunches with a **Developer** menu added.

**3. Open the configuration window**

From the **Developer** menu, choose **Configure Third-Party Inference**. This is the correct option for Claude for Government despite the name.

**4. Enter the bootstrap address**

In the window's left sidebar, click **Source**, which on an unconfigured machine appears last in the list and is dimmed but is still clickable. Enter the full address from [The bootstrap address](#the-bootstrap-address) in the **Bootstrap config URL** field. You do not need to change any other field, because Claude for Government supplies the provider, credentials, and model list after sign-in. A **Trust bootstrap-delivered settings** switch (the `trustBootstrapDelivery` key) appears once the field has a value. Leave it off. With the switch on, the app trusts everything your Claude for Government host delivers without asking, including connectors and helper scripts that run on the device. That is the same trust the app extends when the bootstrap address comes from machine-wide device management. If you do turn it on, first confirm that the bootstrap address is on your Claude for Government host.

**5. Apply and sign in**

Click **Apply Changes**, then click **Save & Restart** and let the app relaunch. The sign-in screen now offers **Sign in with your organization** alongside the claude.ai option. Choose it. The app shows a pairing code and opens the sign-in page in your browser. Sign in with your agency credentials, confirm that the code in the browser matches the one in the app, and approve.

**6. Confirm the account**

Switch back to Claude. The app shows **Continue as** and the email address that signed in. Check that the address is yours, then click **Continue**.

**7. Allow the gateway address**

After sign-in, the app opens a small **Apply settings from your organization?** window that lists a **Gateway base URL**, the address that Claude for Government sends the app to use for model inference. Expand **Gateway base URL** and confirm that the address is on your Claude for Government host, then click **Allow**. The app applies none of your organization's settings until you click **Allow**.

If the address is not on your host, do not click **Allow**. Reopen the configuration window from the **Developer** menu, correct the **Bootstrap config URL** in its **Source** section, click **Apply Changes**, and then click **Save & Restart** so that the app relaunches with the corrected address. If the app has no **Developer** menu, repeat the **Enable developer mode** step. Choosing **Quit**, pressing Esc, or closing the window quits the app, and it asks again the next time it opens. For why the app asks and the other settings this prompt can cover, see [Keys that require user consent](/docs/third-party/claude-desktop/bootstrap#keys-that-require-user-consent).

**8. Run the verification checklist**

Work through [Confirm it worked](#confirm-it-worked).

After the test, the same configuration window has an **Export** menu that produces files for your management system, listed under [Export the profile](/docs/third-party/claude-desktop/mdm#2-export-the-profile). If the app has no **Developer** menu, repeat the **Enable developer mode** step. Before exporting, make sure **Trust bootstrap-delivered settings** in the **Source** section is off so the exported files do not carry it. Before you deploy a profile made from these files, make sure it sets the keys listed under [Deploy to your fleet](#deploy-to-your-fleet).

## Deploy to your fleet

<video aria-label="Video walkthrough: Deploy to your fleet" />

Video: Deploy to your fleet (1 min 26 s). Narrated with an AI-generated voice, with on-screen captions.

[Transcript](/docs/government/video-walkthroughs#deploy-to-your-fleet)

Push both the app installer and the configuration profile through your device management system.

The profile needs these keys. In the macOS and Windows profiles, write every value as a string, including `true`. The Linux file uses native JSON types.

| Key | Value | Purpose |
| - | - | - |
| `bootstrapUrl` | `https://<claude-for-government-host>/gateway-api/user/bootstrap` | Required. Points the app at Claude for Government. |
| `disableDeploymentModeChooser` | `true` | Required. Hides the claude.ai sign-in option. Claude for Government also sends this setting, but the profile must set it too (see [`disableDeploymentModeChooser`](/docs/third-party/claude-desktop/configuration#disabledeploymentmodechooser) in the Claude Desktop configuration reference). |
| `deploymentMode` | `3p` | Required on Claude Desktop 4.16336.0 or later. Keeps the app on Claude for Government. Earlier versions read `disableDeploymentModeChooser`, so set both. |

No other keys are needed to connect the app; Claude for Government [supplies everything else](/docs/third-party/claude-desktop/bootstrap) per user after sign-in. If your agency distributes Claude Desktop updates itself, [Automatic updates](#automatic-updates) describes one more key to add.

Once the app loads a user's configuration from Claude for Government, it [ignores the profile's value](/docs/third-party/claude-desktop/configuration-format#which-configuration-source-applies-on-a-device) for most other keys, even a key that has no matching setting on the Config page. Add a key only if the Claude for Government documentation tells you to or the [configuration reference](/docs/third-party/claude-desktop/configuration) labels it **MDM only**.

Leave these keys unset:

* Keys for a separate sign-in provider, such as **`bootstrapOidc`** and **`inferenceGatewayOidc`**, do not work with Claude for Government, because you cannot connect the app directly to your identity provider
* **`deploymentDisplayName` and `deploymentDisplaySubtitle`**, which name the connection in the app's window, are discarded once the app downloads the user's configuration after sign-in
* Keys that turn Chat, Cowork, Code, or Advanced file analysis on or off, such as **`desktopHome`**, **`coworkTabEnabled`**, and **`chatAdvancedFileAnalysisEnabled`**, because the app follows [Product availability](/docs/government/config/settings#product-availability) on the Config page

### macOS

Claude Desktop reads managed preferences in the `com.anthropic.claudefordesktop` domain. Deploy a configuration profile that sets the keys in that domain. Have your management system install the profile for the whole computer, as a [machine profile](/docs/third-party/claude-desktop/mdm#4-deploy-the-configuration), not for one user account, and keep every key in that one profile.

```xml theme={null}
<key>bootstrapUrl</key>
<!-- substitute the Claude for Government host -->
<string>https://<claude-for-government-host>/gateway-api/user/bootstrap</string>
<key>disableDeploymentModeChooser</key>
<string>true</string>
<key>deploymentMode</key>
<string>3p</string>
```

For a `.mobileconfig` to start from, use the **Export** menu described under [Configure a single machine](#configure-a-single-machine). Before you upload the file, make sure it sets the keys above, and change `PayloadScope` to `System` if it says `User`.

If you deployed a user-level profile, copy all its keys into the computer-level (machine) profile. On a Mac that has both, do this before the app updates, because newer versions ignore the user-level profile.

### Windows

Claude Desktop reads string (`REG_SZ`) values by name under `HKLM\SOFTWARE\Policies\Claude`. Deliver them with Intune, Group Policy, or any tool that writes machine policy. As a `.reg` file:

```text theme={null}
Windows Registry Editor Version 5.00

[HKEY_LOCAL_MACHINE\SOFTWARE\Policies\Claude]
; substitute the Claude for Government host
"bootstrapUrl"="https://<claude-for-government-host>/gateway-api/user/bootstrap"
"disableDeploymentModeChooser"="true"
"deploymentMode"="3p"
```

Before you deploy a `.reg` file from the **Export** menu, check that the line in square brackets names `HKEY_LOCAL_MACHINE`, and change it if it does not. Under `HKEY_CURRENT_USER`, the app asks each user to allow the gateway address after sign-in, as in the **Allow the gateway address** step under [Configure a single machine](#configure-a-single-machine).

Keep every value in the same hive as `bootstrapUrl`, because once any value exists under `HKLM\SOFTWARE\Policies\Claude` the app ignores `HKEY_CURRENT_USER` entirely.

Cowork, the agentic workspace in Claude Desktop, requires the **Virtual Machine Platform** Windows optional feature. The [Windows fleet checklist](/docs/government/deploy-desktop/windows-checklist) covers [that feature](/docs/government/deploy-desktop/windows-checklist#cowork-virtualization) and the remaining Windows prerequisites, and explains what to do [if some devices are not ready for Cowork](/docs/government/deploy-desktop/windows-checklist#if-some-devices-are-not-ready-for-cowork).

### Linux

Place a JSON file at `/etc/claude-desktop/managed-settings.json` containing these keys at the top level.

```json theme={null}
{
  "bootstrapUrl": "https://<claude-for-government-host>/gateway-api/user/bootstrap",
  "disableDeploymentModeChooser": true
}
```

Once the device runs Claude Desktop 4.16336.0 or later, add `"deploymentMode": "3p"`. Earlier versions treat a key they don't recognize in this file as an error.

The file must be a regular file (not a symlink), and the file and its directory must be owned by root and must not be group- or world-writable. [The Linux configuration file](/docs/third-party/claude-desktop/configuration-format#the-linux-configuration-file) in the Claude Desktop documentation describes what the app does when the permissions are wrong.

### Order of deployment

Deploy the configuration before the app wherever you can. A user whose device already has the profile opens Claude Desktop for the first time and lands directly on the Claude for Government sign-in screen, with no opportunity to sign in to claude.ai by mistake. The app reads managed configuration at launch. After you change the profile on a device where the app is already running, have the user fully quit it, including from the menu bar or system tray, and reopen it.

Once the profile sets `bootstrapUrl`, `disableDeploymentModeChooser`, or any other key except [the few that Claude Desktop exempts](/docs/third-party/claude-desktop/mdm#update-keys-and-managed-precedence), the device is managed. The in-app configuration window becomes read-only, and the app ignores any configuration saved in that window.

Turning on developer mode does not change this: the configuration window stays read-only, so users can view the connection there but not change it. If a group of users needs a different connection, scope a different profile to their devices in your management system, or leave those devices without a profile and set them up as described under [Configure a single machine](#configure-a-single-machine). Removing the profile returns the device to local control.

### Automatic updates

On macOS and Windows, Claude Desktop downloads and installs its own updates by default. If your agency distributes Claude Desktop updates itself, turn automatic updates off in both of the following places so that devices stop updating themselves.

* **On the Config page.** Have a tenant administrator turn on [Block automatic updates](/docs/government/config/settings#block-automatic-updates) and [lock](/docs/government/config/overview#locks) it, so that no level below theirs can turn updates back on. An organization owner can turn it on for their own organization but can't lock it.
* **In the profile.** Add `disableAutoUpdates` with the value `true` beside [`bootstrapUrl`](#the-bootstrap-address) in the [macOS](#macos) or [Windows](#windows) profile of each device that should stop updating. The app then follows the Config page setting whenever it starts with a user signed in and can reach Claude for Government. It follows this key at other starts, such as after a user signs out.

A change takes effect after the app restarts. To turn automatic updates back on, undo both. If you leave automatic updates on, see [Restart deadline for updates](/docs/government/config/settings#restart-deadline-for-updates).

Where automatic updates stay on, Claude Desktop 18.35363.0 or later doesn't check for updates on a device with your profile until the user has signed in to Claude for Government. To update a device before that, deploy the new version yourself.

On Claude Desktop versions earlier than 1.25927.0, the Config page setting alone does not reliably stop updates. On those versions, the app follows the profile's key at every start, so automatic updates stay off for signed-in users too, until you remove the key.

#### If a Mac asks for an administrator's credentials

On a Mac, macOS can ask a user who is not an administrator for an administrator's credentials before an update installs, with the message **An update is ready to install. Claude is trying to add a new helper tool.** The user can click **Cancel** and keep working, and is asked again later. Claude Desktop 18.57950.0 or later can first show **Claude needs an administrator to update** or **Update with admin password**, and macOS asks after the user starts the update from there.

* **On a Mac that one person uses.** To stop the message, deploy the `.pkg` of Claude Desktop 7.37095.0 or later, following [Update Claude Desktop on Macs with standard user accounts](/docs/third-party/claude-desktop/updates#update-claude-desktop-on-macs-with-standard-user-accounts). Updates then install without the message once the user has signed in to Claude for Government. If the message comes back, deploy the `.pkg` again the same way.
* **On a Mac that several people use.** The `.pkg` [doesn't stop the message for everyone](/docs/third-party/claude-desktop/updates#update-claude-desktop-on-macs-with-standard-user-accounts). Instead, add `disableAutoUpdates` to the Mac's profile, and have a tenant administrator turn on and lock **Block automatic updates** for a [directory group](/docs/government/config/overview#group-specific-settings) that includes those people. Before choosing the group, see [When someone belongs to more than one group](/docs/government/config/overview#when-someone-belongs-to-more-than-one-group). Then deploy each new version yourself, to every Mac and Windows computer that the group's members use.

#### Updates on Linux

On Linux, the app does not download or install its own updates. With the standard installer, apt installs them, and with the [offline installer](/docs/third-party/claude-desktop/offline-installation#update-the-offline-package-on-linux), you deliver each new version. The **Block automatic updates** setting and the `disableAutoUpdates` key do not change these updates. To stop the app's own check of Anthropic's [update hosts](/docs/third-party/claude-desktop/telemetry#required-egress-paths) for a new version, use both, with the key in the [Linux file](#linux). To keep Linux devices on the versions your agency distributes, follow [Auto-updates](/docs/third-party/claude-desktop/telemetry#auto-updates) in the Claude Desktop documentation.

## Confirm it worked

<video aria-label="Video walkthrough: Verify a managed device and spot common failures" />

Video: Verify a managed device and spot common failures (1 min 35 s). Narrated with an AI-generated voice, with on-screen captions.

[Transcript](/docs/government/video-walkthroughs#verify-a-managed-device-and-spot-common-failures)

Run through these checks on a configured machine from either path.

**1. Check the sign-in screen**

Launch the app. The sign-in screen offers **Sign in with your organization**. If the profile sets `disableDeploymentModeChooser` to true, the claude.ai sign-in option is hidden. If only the claude.ai sign-in appears, the configuration did not reach the app.

**2. Check that the device is managed**

On a device that received the profile through your management system, open the configuration window (the second and third steps of the single-machine path). It should be read-only with a banner noting that your organization manages the configuration. If it is still editable, no recognized key reached the app, even if your management console reports the profile as delivered. The diagnostic report (next step) shows what the app read.

**3. Generate a diagnostic report**

From **Help**, choose **Troubleshooting**, then **Generate Diagnostic Report**, and click **Export to file**. In the saved `.zip` file, `managed-config.txt` shows where the configuration was read from and each key's configured or default value, and lists anything it could not parse under `Parse errors`. Secret values are redacted. If the report has no such file, no configuration reached the app.

**4. Sign in and send a message**

Sign in as a provisioned test user. If the app asks **Apply settings from your organization?**, answer it as in the **Allow the gateway address** step under [Configure a single machine](#configure-a-single-machine). Claude replies, and the model picker lists the models you expect for that user's seat tier.

**5. Confirm per-user settings arrived**

After sign-in, what the app offers matches that user's [product availability](/docs/government/config/settings#product-availability) settings, and any organization-managed connectors appear in the app. One end-to-end test is to set a short [banner message](/docs/government/config/settings#appearance) on the tenant [Config](/docs/government/tenant-admin/configuration) page during rollout; if the message appears across the top of the app after sign-in, per-user delivery is working. If sign-in succeeds but none of these settings arrive, re-check the configured address.

## Troubleshooting

| What you see | Likely cause | What to do |
| - | - | - |
| Only the claude.ai sign-in screen; no organization option | The configuration never reached the app: the profile was not delivered, a key name is misspelled, the value is in the wrong location or registry type, or the app was not relaunched after the change. On a Mac, `bootstrapUrl` may not be in the [computer-level profile](#macos). A profile that sets a key such as `desktopHome` or an `otlp*` telemetry key but no `bootstrapUrl` also produces this screen, even on a device that was set up in the app's configuration window | Verify delivery in your management console and check a [diagnostic report](#confirm-it-worked). If the profile has no `bootstrapUrl`, add it or remove the profile. On a Mac with both profiles, copy all your keys into the computer-level one. Then fully quit and reopen the app |
| A message at launch that begins "Ask your IT administrator to put every Claude setting in this Mac's machine profile", or, on Claude Desktop versions earlier than 19.9903.0, a box that begins "Claude's settings on this Mac need attention from your IT administrator" | The Mac has a user-level profile that sets keys the computer-level profile doesn't | Copy those keys into the [computer-level profile](#macos), or remove the user-level profile. Then fully quit and reopen the app |
| Sign-in times out, or the browser says the code expired | The app stops waiting after about five minutes | Start sign-in again; a fresh code is issued |
| Sign-in fails as soon as the user chooses **Sign in with your organization**, and `main.log` says that an address "must be same-origin" as the configured host. The sign-in screen can say **This server isn't set up for sign-in** | `bootstrapUrl` points at an alias that your agency operates, rather than the host provided to your agency (see [The bootstrap address](#the-bootstrap-address)) | Use the host provided to your agency in `bootstrapUrl`, exactly as provided, redeploy the profile, then fully quit and reopen the app |
| The diagnostic report or `main.log` shows "Managed configuration is invalid; local settings are disabled until it is fixed" | The app detected a managed profile but could not read any of its values | Correct the profile and redeploy. The [diagnostic report](#confirm-it-worked) lists what the app could not parse |
| Signed in, but the model picker is empty, or the app shows a **Configuration can't be used** or **Your organization's settings can't be used** banner whose **Details** or **Copy report for IT** text says the provider returned no usable models | The user has no seat tier, or none of the tier's models is available in Claude for Government. Nothing is wrong with the device's configuration | Have an organization owner check the user's seat tier on the [Users](/docs/government/org-admin/users) page and the tier's models on the [Seat tiers](/docs/government/org-admin/seat-tiers) page |
| An **Apply settings from your organization?** window appears after sign-in or at every launch, or the app quits when the user dismisses that window | The bootstrap address was entered in the app or set per user (for example under `HKEY_CURRENT_USER`), and the user has not yet clicked **Allow** | Have the user answer it as in the **Allow the gateway address** step under [Configure a single machine](#configure-a-single-machine). If the address is not on your host, check the bootstrap address configured on that device. To stop the prompt across a fleet, deliver the bootstrap address through machine-wide device management, as described under [Deploy to your fleet](#deploy-to-your-fleet) |
| The browser shows a connection error instead of Claude for Government or its sign-in page: "Secure Connection Failed" with `PR_CONNECT_RESET_ERROR` in Firefox, or `ERR_CONNECTION_RESET` in Chrome | A web filter, firewall, or proxy reset the connection, either on your agency's network or on the Claude for Government side. | If the address opens in another browser on the same computer, check the first browser's proxy and DNS settings. Otherwise, open the address from outside your agency's network, for example on a phone using cellular data. If the phone shows a web page, not a connection error, have your network team allow the host in that address and the hosts described under [Network access](#network-access). If the phone also fails, or the team finds no block, contact your Anthropic representative with the address, the time and time zone of the error, and your network's public IP addresses. |
| During sign-in, the browser shows a Microsoft page titled "You cannot access this right now", sometimes in one browser but not in another | Microsoft Entra ID shows this page when one of your agency's Conditional Access policies blocks the sign-in, for example a policy that limits which browsers, devices, or locations can sign in. The refusal happens before the sign-in reaches Claude for Government, so nothing in the app or in this portal changes it. | Ask your identity team to find the failed sign-in in the identity provider's sign-in logs. Adjust the policy, or have the user sign in from a browser or device the policy allows (Claude Desktop opens sign-in in the computer's default browser). |
| The app shows a **Sign in again** button with a message such as **Your session has expired** or **Couldn't verify your sign-in**, or a device that was already set up opens to the sign-in screen | The user's Claude for Government session ended. A session ends after a period of inactivity that the [**Session idle timeout**](/docs/government/config/settings#session-idle-timeout) setting controls, or when it reaches the [**Maximum session length**](/docs/government/config/settings#maximum-session-length) if one is set. A session also ends when the user or an administrator signs it out. Leaving the app open does not by itself keep a session alive. [How long sessions last](/docs/government/account/sessions#how-long-sessions-last) lists other ways a session ends | Have the user sign in again. If people are asked to sign in more often than you intend, ask a tenant administrator or organization owner to review **Session idle timeout** and **Maximum session length** on the [Config](/docs/government/tenant-admin/configuration) page |
| A **Configuration sync issue** banner on a Claude Desktop version earlier than 1.34493.0 | On these versions, an ended session can appear as this banner. Versions earlier than 1.32352.0 that ask for the **Apply settings from your organization?** approval also show it, with "bootstrap response is missing required field(s): inferenceGatewayBaseUrl" | Update the app to the latest version, then sign in again or answer the prompt |
| A notice says "Claude may stop connecting to some older servers", or a window is titled **Some servers may need an update** | The notice is an advance warning | Follow [Notice about older servers](/docs/third-party/claude-desktop/older-servers) |
| **This version of Claude Desktop is too old for the Code tab** | The app's [agent helper](/docs/third-party/claude-desktop/installation-troubleshooting#endpoint-security-software) is older than Claude for Government accepts in Code, because the app is out of date or hasn't downloaded its new helper. Chat and Cowork aren't affected | [Update the app](#before-you-begin), allow [`downloads.claude.ai`](#network-access), then restart the app |
| In Chat, Claude can't open a Word, Excel, or PowerPoint file that the user attached, or can't work with a very large PDF | The app is out of date, [**Advanced file analysis in Chat**](/docs/government/config/settings#advanced-file-analysis-in-chat) isn't in effect for the user, or Claude Desktop can't start Claude's workspace on the device | [Update the app](#before-you-begin). Then have a tenant administrator or organization owner look up the user in [**Compare config across levels**](/docs/government/config/overview#comparing-settings-across-levels) and check that **Claude Desktop home** isn't **Chat only** and that **Advanced file analysis in Chat** and **Shell commands** are on. On Windows, check that the user is running Claude Desktop installed from the [`.msix` package](/docs/government/deploy-desktop/windows-checklist#installer-and-packaging), and that the device has the latest Windows update and meets the [Cowork virtualization](/docs/government/deploy-desktop/windows-checklist#cowork-virtualization) requirements |
| **Couldn't attach**, with "files from this location are limited to 400MB" | The file is larger than 400 MB, and it is in OneDrive or on a drive other than the computer's main one | Have the user copy the file to a folder on the computer's main drive that OneDrive doesn't sync, such as Downloads, and attach it from there |
| [Web search](/docs/government/config/settings#web-search) is on for your organization, but a user does not have it, and under **Plugins > Connectors** (**Customize > Connectors** on [earlier versions](/docs/government/desktop/plugins#find-and-install-plugins)), **Web Search** shows as not connected and **Connect** fails, while chat works | A firewall or secure web gateway on that user's network path filters traffic by application. Claude Desktop connects to web search on your Claude for Government host over HTTPS, and such equipment can classify that connection as Model Context Protocol (MCP) traffic and block it even when the host itself is allowed. | Ask your network team to allow this traffic to your Claude for Government host for the affected users. The user's `main.log` records each failed attempt, including any block page the network returned. Then have the user select **Connect** next to **Web Search**, or restart the app. |
| The app shows **Couldn't download Claude's workspace**, or **Failed to start Claude's workspace** with a download error under it, or a session fails to start with **Couldn't download Claude Code** or **Couldn't install Claude Code** ("Host Claude Code binary not available" in Chat and Cowork before Claude Desktop 6.6395.0) | Claude Desktop could not download a complete, verified copy of the Cowork workspace or the [agent helper](/docs/third-party/claude-desktop/installation-troubleshooting#endpoint-security-software) from `downloads.claude.ai`. | Follow [Cowork workspace or Claude CLI fails to download](/docs/third-party/claude-desktop/installation-troubleshooting#workspace-or-claude-cli-fails-to-download) in the Claude Desktop documentation. |
| Chat conversations, Cowork tasks, or Code sessions fail to start with **Claude Code crashed**, **Claude Code couldn't start** (in Chat and Cowork from Claude Desktop 5.1231.0), or **Managed settings kept Claude Code from starting**, and `main.log` says that Claude Code "is newer than the maximum version allowed by your organization" | The device's [Claude Code managed settings](/docs/government/deploy-claude-code/configure#deploy-the-settings) set a maximum version below the Claude Code in Claude Desktop's [agent helper](/docs/third-party/claude-desktop/installation-troubleshooting#endpoint-security-software), which runs Chat, Cowork, and Code. An app update can bring a newer Claude Code | Raise or remove [`requiredMaximumVersion`](https://code.claude.com/docs/en/settings-reference#requiredmaximumversion) in those settings on the device |
| On a Windows device, the app shows **A Windows security policy is blocking Claude's workspace** | A Group Policy or MDM policy applied to the device assigns the **Log on as a service** right without the `NT VIRTUAL MACHINE\Virtual Machines` group, or lists that group under **Deny log on as a service** | Follow [Windows security policy blocks the Cowork workspace](/docs/third-party/claude-desktop/installation-troubleshooting#windows-security-policy-blocks-the-workspace) in the Claude Desktop documentation. |

For anything else, the app writes its log to `~/Library/Logs/Claude-3p/main.log` on macOS, `%LOCALAPPDATA%\Claude-3p\logs\main.log` on Windows, and `~/.config/Claude-3p/logs/main.log` on Linux (`~/.config/Claude/logs/main.log` until the app is configured). The diagnostic report from the verification checklist produces a bundle that you can send to your Anthropic representative. [Review it first](/docs/third-party/claude-desktop/installation-troubleshooting#generate-a-diagnostic-report).

## Things to know

* Configuration changes made in this portal do not need to be pushed to devices. The app re-checks Claude for Government for changes about every 10 minutes (about every 30 minutes on Claude Desktop versions earlier than 1.46388.1) and at each launch. See [When changes take effect](/docs/government/config/overview#when-changes-take-effect).
* New and retired models appear in the model picker without any profile change; model access is controlled through [seat tiers](/docs/government/org-admin/seat-tiers). [Models in Claude Desktop](/docs/government/desktop/models) covers a model that needs a newer version of Claude Desktop.