# Windows fleet checklist
Source: https://claude.com/docs/government/deploy-desktop/windows-checklist

Windows device, MSIX installer, application control, and virtualization checks to make before you deploy Claude Desktop for Claude for Government.

> **Who this is for:** IT administrators and desktop engineering teams who are preparing a Windows fleet for Claude Desktop connected to Claude for Government.

Use this checklist to confirm what your devices and policies need before you push Claude Desktop to a Windows fleet. Several items concern the virtual machine that Claude Desktop runs on each device for Cowork, the agentic workspace in Claude Desktop, and for Advanced file analysis in Chat. When every item is in place, follow [Connect Claude Desktop to Claude for Government](/docs/government/deploy-desktop/configure) to deliver the managed settings and the app.

## Device requirements

* **Windows version and architecture.** See the Claude Desktop [system requirements](/docs/third-party/claude-desktop/installation#system-requirements). Devices in Windows S mode cannot run Claude Desktop. On Windows 10 and Windows Server 2022, deploy [Claude Desktop 6.28899.6](/docs/cowork/changelog#v6-28899-6) or later, because Cowork can fail to start there on earlier versions.
* **Memory and disk.** Plan for at least 8 GB of memory and about 20 GB of free space on the drive that holds `%LOCALAPPDATA%`. Cowork keeps its workspace there. On a device with less memory, Cowork tasks can run slowly or fail.

## Installer and packaging

* **Use the `.msix` package.** Cowork and Advanced file analysis in Chat are available only when Claude Desktop is installed from the `.msix` package. When you replace a legacy `.exe` install, deploy a [current version](/docs/government/deploy-desktop/configure#before-you-begin) of the `.msix`. See [Install the app](/docs/third-party/claude-desktop/installation#install-the-app).
* **Install machine-wide.** Have your management system (for example Intune or Configuration Manager) provision the package for all users from the system account, or provision it from an elevated PowerShell session with `Add-AppxProvisionedPackage` or the equivalent DISM command. The package registers a Windows service that Cowork uses, so an install run by a standard user fails, and installing it yourself requires a local administrator. The [Windows deployment guide](https://support.claude.com/en/articles/12622703-deploy-claude-desktop-for-windows) covers downloading and distributing the package.
* **Allow trusted app installation.** Make sure Windows policy allows trusted app packages to install from outside the Microsoft Store. If your security baseline configures **Allow all trusted apps to install** (the `ApplicationManagement/AllowAllTrustedApps` policy), set it to enabled. Windows Developer Mode is not required.
* **Intune scripts.** For Intune, Anthropic publishes [install and detection scripts](https://downloads.claude.ai/releases/enterprise/intune/Claude-Intune-README.md) that deploy the `.msix` as a Win32 app, so that Intune keeps reporting the app as installed after the app updates itself.
* **Offline installer.** For networks that cannot reach `downloads.claude.ai`, deploy the [offline installer](/docs/third-party/claude-desktop/offline-installation), which includes the components that the app otherwise downloads from that host, as listed under [Network access](/docs/government/deploy-desktop/configure#network-access). On a device that already has the standard package, follow [Replace the standard package with the offline package on Windows](/docs/third-party/claude-desktop/offline-installation#replace-the-standard-package-with-the-offline-package-on-windows). To keep devices on those networks from updating themselves, see [Automatic updates](/docs/government/deploy-desktop/configure#automatic-updates).
* **Nothing else to pre-install.** The `.msix` package is self-contained, with no separate runtimes or frameworks to install first.
* **Software intake.** The package is MSIX rather than MSI or EXE. If your software intake process names MSI or EXE packages specifically, confirm that it accepts MSIX. An MSIX package installs without prompts when your management system deploys it and takes no vendor-specific switches.
* **Git for Windows.** Code sessions that use a Git worktree need it, and so do [hooks written for Bash](/docs/third-party/claude-desktop/hooks#hooks-on-windows-devices-without-git-for-windows). Claude Desktop versions earlier than 2.9939.2 need it for every Code session. On those versions, install Git on the devices whose users will work in Code, or turn **Code in Claude Desktop** off under [Product availability](/docs/government/config/settings#product-availability) so that users are not prompted to install Git.

## Application control rules

If you enforce application control with AppLocker or App Control for Business (formerly Windows Defender Application Control), allow Claude Desktop by publisher or by package family name rather than by path, and let the rule match any version, so that it keeps matching as the app updates.

| Identifier | Value |
| - | - |
| Package name | `Claude` |
| Package family name | `Claude_pzs8sxrjxfjjc` |
| Publisher display name | Anthropic, PBC |

These values identify the `.msix` package from the download site and the offline installer, and they do not change between versions or architectures.

Claude Desktop runs Chat conversations, Cowork tasks, and Code sessions through an agent helper named `claude.exe`, a separate executable signed by Anthropic. With the standard installer, the app downloads the helper and places it under each user's profile rather than inside the package. The helper runs during conversations, tasks, and Code sessions and connects to your Claude for Government host. If AppLocker executable rules, App Control for Business, or endpoint security software with path-based rules apply on your devices, allow the helper by publisher too, as described under [Endpoint security software](/docs/third-party/claude-desktop/installation-troubleshooting#endpoint-security-software).

## Cowork virtualization

Cowork runs the shell commands that Claude issues inside a dedicated virtual machine that the app manages on each device, and Advanced file analysis in Chat uses the same virtual machine. Users install nothing for this, but each device must be able to start the virtual machine. The [Cowork readiness check](/docs/third-party/claude-desktop/installation#check-device-readiness) verifies most of these requirements on a device without installing anything or signing in. Run it as an administrator so that it can read the service logon right.

* **Virtual Machine Platform.** Enable the **Virtual Machine Platform** optional Windows feature (`VirtualMachinePlatform`) on every device before rollout, for example by running `Enable-WindowsOptionalFeature -Online -FeatureName VirtualMachinePlatform -All -NoRestart` from an elevated PowerShell session, then restart the device so that the feature takes effect. Without the feature, users who have Cowork or Advanced file analysis in Chat see an **Additional setup needed** card. Its **Enable** button asks Windows to run PowerShell as an administrator, which a standard user cannot approve.
* **Hardware virtualization.** Turn on hardware virtualization in each device's firmware (Intel VT-x or AMD-V on x64 devices).
* **Service logon right.** If your security baseline manages the **Log on as a service** right through Group Policy or MDM, include the built-in `NT VIRTUAL MACHINE\Virtual Machines` group (SID `S-1-5-83-0`), and keep it out of **Deny log on as a service**. To check a device and change the policy, follow [Windows security policy blocks the Cowork workspace](/docs/third-party/claude-desktop/installation-troubleshooting#windows-security-policy-blocks-the-workspace) in the Claude Desktop documentation.
* **Uncompressed application data.** Leave `%LOCALAPPDATA%\Claude-3p` out of NTFS compression and Encrypting File System (EFS) policies, which can keep the virtual machine from starting.
* **Virtual desktops.** On virtual desktop infrastructure, the Windows desktops themselves run as virtual machines, so the app's virtual machine can start only where the hosting platform exposes nested virtualization to them. Run the readiness check on one desktop in each pool, and make Cowork and Advanced file analysis in Chat available to virtual desktop users only where the check passes. On desktops that reset when users sign out, also [keep each user's Windows profile](/docs/third-party/claude-desktop/data-storage#virtual-desktops).

### If some devices are not ready for Cowork

You can deploy Claude Desktop to devices that do not yet meet the [Cowork virtualization](#cowork-virtualization) requirements. First, have a tenant administrator or organization owner set **Claude Desktop home** to **Chat only** under [Product availability](/docs/government/config/settings#product-availability) for the devices' users, for example through a [directory group](/docs/government/config/overview#group-specific-settings). With **Chat only** in effect on a [current version](/docs/government/deploy-desktop/configure#before-you-begin) of the app, those users keep Chat (without Advanced file analysis), Code sessions are unaffected, and the app does not download or start the virtual machine or show them the **Additional setup needed** card. Reset **Claude Desktop home** once those devices meet the requirements.

* **The setting follows the user.** **Chat only** applies on every computer the user signs in on, so they also lose Cowork on computers that are ready for it.
* **Office files need the virtual machine.** Without it, Claude can't read Word, Excel, or PowerPoint files that users attach in Chat. Chat also can't preview such files, so users open them in their own apps.

## Configuration, network, and accounts

Confirm the remaining prerequisites on [Connect Claude Desktop to Claude for Government](/docs/government/deploy-desktop/configure): the registry values under [Windows](/docs/government/deploy-desktop/configure#windows), the hosts under [Network access](/docs/government/deploy-desktop/configure#network-access), and the user accounts under [Before you begin](/docs/government/deploy-desktop/configure#before-you-begin).